# Admin API keys
Source: https://claude.com/docs/government/org-admin/admin-api-keys

Admin API keys let organization owners give a script read-only access to their organization's audit events, usage reports, or both.

> **Who this is for:** Owners and Primary Owners who create keys for the security, finance, or reporting tools that read their organization's data.

An admin API key lets a script read your organization's Claude for Government audit events, usage reports, or both, without anyone signing in. Keys are read-only, and a key created in the organization admin portal reads only that organization.

> [!NOTE]
>
> These cases are covered on other pages:
>
> * **A key that reads audit events for every organization in your tenant**: see [Managing API keys](/docs/government/org-admin/compliance-api#managing-api-keys) for the Compliance API
> * **A key that reads usage and estimated cost across organizations in your tenant**: see [Tenant usage keys](/docs/government/tenant-admin/usage-keys)

## What a key can read

You choose what a key can read when you create it, and you can't change the choice afterward.

In the organization admin portal, Owners, Primary Owners, and tenant administrators can select each choice when its setting is on.

| **This key can read** | Setting that must be on |
| - | - |
| **Compliance activity feed**, for the [Compliance API](/docs/government/org-admin/compliance-api) | [**Compliance API**](/docs/government/config/settings#compliance-api) |
| **Usage and cost reports**, for the [Analytics API](/docs/government/org-admin/analytics-api) | [**Analytics API**](/docs/government/config/settings#analytics-api) |

A key created in the organization admin portal with **Usage and cost reports** can read each member's usage and estimated cost, by the hour, with the member's name and email address. Neither API returns conversation content, files, or anything your users type into Claude.

A key that reads only one of the APIs gets a 403 error from the other.

## Create a key

Each organization can hold up to 50 active keys, whatever they read. Revoked keys don't count toward the limit.

1. In the [organization admin portal](/docs/government/org-admin/overview#who-can-access-it), go to **Settings > Admin API keys**.
2. Under **This key can read**, make sure that **Compliance activity feed**, **Usage and cost reports**, or both are selected.
3. Enter a name and click **Create key**.
4. Copy the key and store it somewhere safe, then click **Done**.

> [!WARNING]
>
> The full key is shown **only once**. If you lose it, create a new key and revoke the old one.

## Rotate or revoke a key

Keys never expire, and they aren't tied to the person who created them. To stop a key when someone who has it changes role or leaves, revoke it.

* **Rotate a key without interrupting the tool that uses it**: [create a new key](#create-a-key) with the same choices under **This key can read**, switch the tool to it, confirm that data still arrives, and then revoke the old key.
* **Revoke a key**: go to **Settings > Admin API keys** in the [organization admin portal](/docs/government/org-admin/overview#who-can-access-it), find the key by the last characters in its **Key** column, click **Revoke** in its row, and click **Revoke** in the dialog. Owners, Primary Owners, and tenant administrators can revoke any of the organization's keys. Revoking takes effect immediately and can't be undone, and the next request made with the key returns a 401 error.
* **Rotate or revoke a key created in the tenant admin portal**: a tenant administrator goes to **Settings > Admin API keys** in the [tenant admin portal](/docs/government/tenant-admin/overview), or to **Settings > Compliance API keys** if the portal shows that instead, and follows the same steps there.

Anthropic can also revoke a key created in either portal, such as one that has leaked. [Deactivating an organization](/docs/government/tenant-admin/organizations#deactivating-an-organization) revokes all of its keys, so if Anthropic reactivates the organization, create new keys.

Turning off the [**Compliance API**](/docs/government/config/settings#compliance-api), [**Analytics API**](/docs/government/config/settings#analytics-api), or [**Tenant usage keys**](/docs/government/config/settings#tenant-usage-keys) setting doesn't revoke keys. A key that you don't revoke works again once the setting is back on.