# Analytics
Source: https://claude.com/docs/government/org-admin/analytics

Review your organization's requests, tokens, spend, active users, top users, and credit balance over time, and download the data as CSV files for reporting.

> **Who this is for:** Organization owners who need to understand how their organization is using Claude and how quickly it is consuming credits.

The **Analytics** page shows requests, tokens, spend, top users, and credit balance over time across your organization. Usage figures on this page are compiled from the same metering that enforces your users' spend limits. On the **Overview** tab, times are shown in your browser's time zone.

> [!NOTE]
>
> These cases are covered on other pages:
>
> * **How close each user is to their 5-hour and 7-day limits**: use the **Usage** bars on the [Users](/docs/government/org-admin/users#reset-usage-limits) page
> * **Usage records sent to your own collector**: see [Compliance and telemetry](/docs/government/config/settings#compliance-and-telemetry)

## Managed and self-managed views

Outside the [**Breakdown**](#breakdown-by-member-product-or-model) tab, the page shows usage for one [kind of seat tier](/docs/government/org-admin/seat-tiers#anthropic-managed-versus-self-managed-tiers) at a time, in a view of its own: **Anthropic-managed tiers** or **Self-managed tiers**. Of the two, only **Self-managed tiers** shows spend figures and the credit panel.

## Credits (self-managed view only)

The credit panel appears if your organization manages its billing account or is the only organization on it. Tenant administrators see it either way. It displays the **Credits remaining** for the account your organization draws from, with [how much was used and how much expired](/docs/government/org-admin/billing#billing-account) under it. A **Low balance** badge appears as the balance runs low, and a **Depleted** badge replaces it when no credits remain. When credits expire within 30 days, the panel also shows [how much expires next and the last day you can use it](/docs/government/org-admin/billing#billing-account), in UTC.

The account's 7-day pace is the average daily spend of all its active organizations combined over the trailing 7 days. The panel's runway estimate tells you roughly how many days remain at that pace, taking into account any upcoming expiry that the panel shows. A runway that says "until your credits expire" means that your remaining credits will expire before you spend them all.

The **Credit burndown** chart plots your balance, with markers on the days credits were added and the days credits expired. It projects forward at the 7-day pace to the date you are estimated to reach \$0. The projection steps down on the last day you can use the credits shown as expiring, by the amount that would go unspent.

## Active users

The **Active users** section shows how many distinct people used Claude over fixed periods, as daily, weekly, and monthly active users. A user counts as **active** if Claude answered them at least once in the period.

## Usage

Everything below the **Usage** divider is scoped to a time window that you choose, from **24 hours** to **90 days**. The figures are requests, input tokens, output tokens, and, in the self-managed view, estimated spend. Estimated spend includes input stored or reused through prompt caching. Input tokens do not, so token counts alone understate cost.

* The **By product** table breaks usage down by which Claude product it came from (for example, Claude Desktop or Claude Code). Chat and Cowork activity in Claude Desktop is counted together in a single Claude Desktop row. Code sessions in Claude Desktop run on Claude Code, so they are counted in the Claude Code row along with any use of the standalone Claude Code command-line tool.
* The **By model** table lists each model used in the window.
* The **Top users** table lists the users with the most tokens in the window, and each user's figures combine their usage across all products. Up to 100 users are listed individually, and beyond that a note tells you how many more are not listed. Usage from before a person's move stays with the organization they left.

## CSV exports

Outside the [**Breakdown**](#breakdown-by-member-product-or-model) tab, the **Download** menu saves the page's usage and credit figures as CSV files. **All** downloads a ZIP archive of the current view, one CSV file per table. The other entries download one table each.

* **What an export covers.** Exports follow the view and the time window you have selected. The menu's **Summary** file has the usage totals for that window. Any credit figures in it are the account's latest, whichever window you select.
* **Credit files.** If you can see the credit panel, the menu also offers two files with their own date ranges. **Credit burndown** lists the account's daily spend for the last 30 days, or 90 days when you select the **90 days** window. **Credit top-ups** lists the credits added to the account.
* **Export context.** The ZIP archive includes an `export_info.csv` file recording the export's context, including when it was made, the organization, the view, the window and its date range, and the time zone the dates are in.
* **Per-user data.** The top users file lists the same users as the **Top users** table, up to 100, and adds each user's ID and account status to the columns shown on screen.

To read usage and estimated cost from a script, use the [Analytics API](/docs/government/org-admin/analytics-api). To list more than the top 100 users, use the [**Breakdown**](#breakdown-by-member-product-or-model) tab or the API.

## Breakdown by member, product, or model

The **Breakdown** tab, next to **Overview**, is in beta. It shows usage and [estimated spend](/docs/government/org-admin/analytics-api#what-the-estimated-cost-covers) by member, product, or model for days you choose, including days more than 90 days back. When you group by **Member**, the tab lists every member with usage.

1. Go to **Usage > Analytics** in the [organization admin portal](/docs/government/org-admin/overview#who-can-access-it) and select **Breakdown**.
2. Set **First day** and **Last day** to a range of up to 31 days.
3. Set **Group by**, **Each row covers**, and **Sort by**, and click **Apply**.

Unlike **Overview**, the **Breakdown** tab uses UTC days, and its figures run one to two hours behind. For the same days, its totals match the Analytics API. To see how both differ from **Overview**, read [When totals differ from the Analytics page](/docs/government/org-admin/analytics-api#when-totals-differ-from-the-analytics-page).

The **Members with usage** tile counts up to 10,000 members with any usage, including members who only opened Claude Desktop. [Active users](#active-users) leaves those members out, covers different periods, and shows one [kind of tier](#managed-and-self-managed-views) at a time, so the two counts can differ.

Click **Download CSV** to save the table, up to 50,000 rows.