# Analytics API
Source: https://claude.com/docs/government/org-admin/analytics-api

The Analytics API returns your organization's token usage and estimated cost by day, hour, member, product, or model.

> **Who this is for:** Organization owners and the teams who need their organization's usage and estimated cost in their own tools.

The Analytics API is a read-only HTTP API that returns your organization's token usage and estimated cost, from the same metering as the [Analytics](/docs/government/org-admin/analytics) page. It can return figures for each member, with the member's name and email address. It doesn't return conversation content, files, or anything your users type into Claude.

## Get access to the Analytics API

The API is off by default. To start using it:

1. Go to **Settings > Config** in the [organization admin portal](/docs/government/org-admin/overview#who-can-access-it), expand **Analytics API** under **Admin Console**, turn on its switch, and click **Save changes**.
2. [Create an admin API key](/docs/government/org-admin/admin-api-keys#create-a-key) with **Usage and cost reports** selected.

A key from the organization admin portal reads only its own organization, so to cover several organizations, create a key in each. A tenant administrator can also create a [tenant usage key](/docs/government/tenant-admin/usage-keys) that reads usage across organizations, by whole UTC days and without members.

If **Analytics API** is marked [**Locked by your tenant**](/docs/government/config/overview#locks), only a tenant administrator can change it.

## Send a request to the Analytics API

Send a GET request to one of these paths on your Claude for Government host, which is the domain name in the address of your organization admin portal:

* `/gateway-api/v1/organizations/analytics/usage` for token usage
* `/gateway-api/v1/organizations/analytics/cost` for estimated cost

Send your admin API key in the `x-api-key` header. Every request also needs the `anthropic-beta` header while the API is in beta. This request returns token usage for each model:

```http theme={null}
GET https://<claude-for-government-host>/gateway-api/v1/organizations/analytics/usage?starting_at=2026-10-31T00:00:00Z&ending_at=2026-11-07T00:00:00Z&group_by[]=model
x-api-key: <your-admin-api-key>
anthropic-beta: analytics-usage-cost-2026-08-24
```

A response can take close to a minute, so set your client's timeout to at least 60 seconds.

To copy your full address and a sample curl command, go to **Settings > Admin API keys** in the [organization admin portal](/docs/government/org-admin/overview#who-can-access-it) and find **Calling the Analytics API**.

### Query parameters

The `/usage` and `/cost` paths accept these parameters. To give a parameter that ends in `[]` several values, repeat it, as in `products[]=desktop&products[]=m365`. With curl, add `--globoff` so that it doesn't interpret the `[]`.

| Parameter | Description |
| - | - |
| `starting_at` | Required. The start of the range, as an RFC 3339 timestamp with a UTC offset, such as `2026-10-01T00:00:00Z`. It can't be before July 1, 2026, or more than 365 days ago. |
| `ending_at` | The end of the range, not included, so `2026-11-01T00:00:00Z` ends it after October 31. At most 31 days after `starting_at`. Without it, the range ends at the current time or 31 days after `starting_at`, whichever is earlier. Required with `time_bucket_width`. |
| `time_bucket_width` | Splits the rows by UTC day (`1d`) or hour (`1h`). Without it, a row covers the whole range. |
| `group_by[]` | Splits the rows by any of `actor` (the member), `product`, and `model`. Without it, a row is a total. |
| `products[]` | Returns only usage of these products: `desktop` for Claude Desktop, `claude_code` for Claude Code, or `m365` for Claude for Microsoft 365, as in the Analytics page's [**By product**](/docs/government/org-admin/analytics#usage) table. |
| `models[]` | Returns only usage of these models, named as in the response. Up to 100. |
| `actor_ids[]` | Returns only usage by these members, given by the `user_id` in the response. Up to 100. |
| `exclude_deleted_users` | `true` leaves out the usage of members who are now deactivated or in another organization, so totals drop. Requires `group_by[]=actor`. |
| `order_by` | What to sort by. For usage, `total_tokens` (the default), `output_tokens`, `uncached_input_tokens`, or `requests`. For cost, `amount`. For either, `time`, which takes effect only with `time_bucket_width`. |
| `order` | `desc` (the default) or `asc`. For rows in date order, use `order_by=time` and `order=asc`. |
| `limit` | Rows per page, from 1 to 1000. The default is 1000. |
| `page` | The `next_page` value from the page before. See [Read every page of results](#read-every-page-of-results). |

A misspelled model or member ID returns no rows, not an error.

Daily rows run from midnight to midnight UTC, whatever offset you send. The API rounds both ends of the range down, to midnight UTC for daily rows and to the hour otherwise. To include today in daily rows, set `ending_at` to tomorrow's date at `00:00:00Z`.

## Read the response

Each row in `data` covers one period and one combination of the fields you group by. A day, hour, member, product, or model with no usage has no row. Count a missing row as zero if its period ends at or before `data_refreshed_at`. This is a response to the [example request](#send-a-request-to-the-analytics-api), shortened to one row and three of the `group` fields:

```json theme={null}
{
  "data": [
    {
      "starting_at": "2026-10-31T00:00:00Z",
      "ending_at": "2026-11-07T00:00:00Z",
      "group": {
        "product": null,
        "model": "claude-sonnet-5-5",
        "actor": null
      },
      "usage": {
        "uncached_input_tokens": 297877,
        "cache_creation": {
          "ephemeral_1h_input_tokens": 0,
          "ephemeral_5m_input_tokens": 458327
        },
        "cache_read_input_tokens": 5718706,
        "output_tokens": 166493,
        "total_tokens": 6641403,
        "server_tool_use": {
          "web_search_requests": 0
        },
        "requests": 124
      }
    }
  ],
  "has_more": false,
  "next_page": null,
  "data_refreshed_at": "2026-11-07T04:00:00Z"
}
```

A row from `/cost` has `cost` in place of `usage`. This one, shortened the same way, is from a request with `group_by[]=actor`:

```json theme={null}
{
  "starting_at": "2026-10-31T00:00:00Z",
  "ending_at": "2026-11-07T00:00:00Z",
  "group": {
    "product": null,
    "model": null,
    "actor": {
      "type": "user_actor",
      "user_id": "usr_00000000-0000-0000-0000-000000000000",
      "name": "Carol Demo",
      "email_address": "carol@agency.example.com",
      "deleted": false
    }
  },
  "cost": {
    "currency": "USD",
    "amount": "288.678000",
    "list_amount": "288.678000",
    "requests": 73
  }
}
```

`amount` is in US cents, so `"288.678000"` is about \$2.89.

The usage and cost responses have these fields.

| Field | Description |
| - | - |
| `starting_at`, `ending_at` | The period the row covers, in UTC. |
| `group` | What the row is split by. A field is `null` if you don't group by it, or if the usage has no value for it. The fields in `group` that the examples leave out are `null`. |
| `group.actor` | The member. `deleted` is `true` once a member is deactivated or moved to another organization. After a move, `name` and `email_address` are `null`, and `user_id` stays. |
| `uncached_input_tokens` | Input tokens neither read from nor written to the prompt cache. |
| `cache_creation` | Input tokens written to the prompt cache, split into 5-minute and 1-hour cache writes. |
| `cache_read_input_tokens` | Input tokens read from the prompt cache. |
| `output_tokens` | Tokens that Claude generated. |
| `total_tokens` | Input and output tokens together, including input written to or read from the prompt cache. |
| `server_tool_use` | `web_search_requests` is `0`. |
| `requests` | Requests that reached Claude, including ones that were canceled or that ended in an error. |
| `amount`, `list_amount` | Estimated cost in US cents, as a string. `list_amount` equals `amount`. |
| `has_more`, `next_page` | Whether more rows remain, and the value of `page` that reads them. See [Read every page of results](#read-every-page-of-results). |
| `data_refreshed_at` | The time the figures run up to, as described under [How current the figures are](#how-current-the-figures-are). |

### What the estimated cost covers

`amount` covers usage on [self-managed tiers](/docs/government/org-admin/seat-tiers#anthropic-managed-versus-self-managed-tiers). It is an estimate, not your invoice.

> [!NOTE]
>
> **Anthropic-managed tiers.** If your agency buys seats, usage on those tiers is covered by the seat price, so it adds `0` to `amount`. The API's token and request figures still include it.

### When totals differ from the Analytics page

For the same UTC days, the API's totals match those on the [Analytics](/docs/government/org-admin/analytics) page's [**Breakdown**](/docs/government/org-admin/analytics#breakdown-by-member-product-or-model) tab. The page's other totals can differ for these reasons:

* **Seat tiers**: the API counts [Anthropic-managed and self-managed tiers](/docs/government/org-admin/seat-tiers#anthropic-managed-versus-self-managed-tiers) together, and the other totals show one kind at a time.
* **Cached input**: `total_tokens` includes input written to or read from the prompt cache. Outside the **Breakdown** tab, the page's input tokens leave it out, as `uncached_input_tokens` does.
* **Time**: the other totals follow your browser's time zone and include the latest usage.
* **Shared billing accounts**: the **Credit burndown** chart and its CSV file count the spend of all organizations on the [billing account](/docs/government/overview#billing-accounts) together, apart from deactivated ones.

### How current the figures are

The figures are one to two hours behind, and run up to `data_refreshed_at`. For example, a request sent at 15:30 UTC returns usage up to 14:00. When a row's `ending_at` is later than `data_refreshed_at`, the row covers only part of its period, so read it again later. When `data_refreshed_at` is `null`, no usage in the range is available yet.

A request to Claude is counted when it ends, in the hour it started, so an hour's figures can still rise after you read them.

### Read every page of results

While `has_more` is `true`, send the same request again with `page` set to the value of `next_page`. Without `page`, you get the first page again. Send the other parameters as they were. You can change `limit`.

For example, this query reads every member's usage for October, 1,000 members at a time:

```text theme={null}
?group_by[]=actor&limit=1000&starting_at=2026-10-01T00:00:00Z&ending_at=2026-11-01T00:00:00Z
```

For the next 1,000, add `&page=` and the value of `next_page`.

## Rate limits

An organization can send about 60 requests per minute, across all its keys, and four at the same time. A request over either limit returns a 429 error.

## Troubleshoot errors

An error response is JSON. Its `error` object has a `message`, and can have a `code` and a `request_id` to give your Anthropic representative.

| Status | Message or code | What to do |
| - | - | - |
| 400 | `The analytics API is not enabled for this organization.` | Turn on the [**Analytics API**](/docs/government/config/settings#analytics-api) setting. |
| 400 | `beta_header_required` | Send the `anthropic-beta` header. |
| 400 | `Extra inputs are not permitted` | Check the name of the parameter, including its `[]`. |
| 400 | `must be an RFC 3339 timestamp with a UTC offset` | Use the form `2026-10-01T00:00:00Z`. If you build the URL yourself, write a `+` in an offset as `%2B`. |
| 400 | `cursor_param_mismatch` | Start again from the first page, without `page`. |
| 400 | `query_too_large` | Use a shorter range. |
| 401 | `x-api-key header is required` | Send the key in the `x-api-key` header. A key sent as `Authorization: Bearer` isn't read, so set the header yourself if your client or SDK sends only that. |
| 401 | `invalid or revoked admin API key` | Check the key, or [create a new one](/docs/government/org-admin/admin-api-keys#create-a-key). [Deactivating an organization](/docs/government/tenant-admin/organizations#deactivating-an-organization) revokes its keys. |
| 403 | `missing_scope` for `read:analytics` | Use a key from the organization's **Admin API keys** page that was created with **Usage and cost reports**. For a key from the tenant admin portal, see [Tenant usage keys](/docs/government/tenant-admin/usage-keys). |
| 403 or 404 | `missing_scope` for `read:compliance_activities`, or `no such Compliance API endpoint` | The request went to the Compliance API's address, so a new key won't help. Send it to the [Analytics API's address](#send-a-request-to-the-analytics-api). |
| 403 | `tenant_restriction_violation` | See [Tenant restrictions](/docs/government/tenant-admin/tenant-restrictions). |
| 404 | `no such Analytics API endpoint` | Use a path that ends in `/usage` or `/cost`. |
| 414 | `Request URL is over 8 KiB or has more than 256 query parameters` | Send fewer values, in several requests. |
| 429 or 503 | `rate_limited`, `too_many_in_flight`, or `reports_unavailable` | Wait the number of seconds in the `Retry-After` header and try again. |
| 504 | `query_timeout` | Use a shorter range, or group by fewer fields. |