# Billing
Source: https://claude.com/docs/government/org-admin/billing

See the balance your organization spends from, the spend caps set on it, and its seats, and what happens as the billing account's balance runs low.

> **Who this is for:** Organization owners who want to see the balance their organization spends from, any spend caps set on it, and its seat allocation.

A **billing account** is the funding pool that pays for one or more organizations in your tenant. Your organization's usage on [self-managed seat tiers](/docs/government/org-admin/seat-tiers#anthropic-managed-versus-self-managed-tiers) draws directly from this account's balance, and Anthropic adds credit to the account.

> [!NOTE]
>
> The **Billing** tab appears in the navigation when the billing account is active and your own organization is active on it. Funding is arranged with Anthropic by your tenant administrators; contact them about credits or spend caps.

## Billing account

The page shows the account's available balance if your organization uses self-managed seat tiers and either manages the account or is the only organization on it. Otherwise it says why no balance is shown. The balance is shared by every organization the account funds. Your organization's usage is shown on the [Analytics](/docs/government/org-admin/analytics) page.

Under the balance, the page shows:

* **Used and expired.** How much was used and how much expired unspent since credit was last added, for example "\$20,000.00 used (5%) · \$280,000.00 expired". With the balance, they add up to the total beside it, and both return to zero the next time credit is added. The bar's length shows only what was used, and its color follows the spend alerts.
* **Expiring next.** When credits expire within 30 days, how much expires next and the last day (in UTC) you can use it, for example "\$5,000.00 expires on Mar 31, 2027".

The page also shows the [spend caps](/docs/government/tenant-admin/credits#how-billing-works) currently set on your organization. These caps are set by your tenant administrator and cannot be changed here. A cap of \$0 pauses your organization's spending from the account.

As the account's balance runs low, and again when it runs out and requests are refused, a spend-alert banner appears on every page of the organization admin portal and an email is sent to your organization's Owners and Primary Owners. For an organization that can see the balance, both say what percentage of its credits is left, not counting credits that expired. The banner stays in place until Anthropic adds more credits to the account. People on Anthropic-managed seat tiers keep working, so [moving someone to one](/docs/government/org-admin/users#assigning-a-seat-tier) gets them working again. An organization that has only Anthropic-managed seat tiers gets neither banner nor email, so moving everyone to them and [deleting your self-managed tiers](/docs/government/org-admin/seat-tiers#deleting-a-tier) also clears the banner.

## Seats

The **Seats** section shows the seats allocated to your organization. Whoever manages the billing account can change them:

* **Your tenant administrators manage the account.** Ask a tenant administrator.
* **Your organization manages the account.** A Primary Owner sees the account's seat pool here. Enter the number you want for each tier and click **Save**. The change takes effect immediately.

If a save is refused, see [Change seat allocations](/docs/government/tenant-admin/seats#change-seat-allocations). For who is seated when seats are added, see [How seats are assigned automatically](/docs/government/org-admin/seats#how-seats-are-assigned-automatically).