# Compliance API
Source: https://claude.com/docs/government/org-admin/compliance-api

Stream your organization's audit events into a SIEM or log management system.

> **Who this is for:** Organization owners, tenant administrators, and the security or compliance teams who connect Claude for Government to their agency's log management or SIEM platform.

The Compliance API is a read-only HTTP endpoint that lets your security tools pull a continuous feed of audit events covering administrative activity across your organization, such as sign-ins, role changes, key creations, and seat assignments. A scheduled job can poll the endpoint and forward each event to a SIEM such as Splunk or Microsoft Sentinel.

The API is available to every Claude for Government organization by default, and it is read-only, so a compromised key cannot change anything in your organization.

## Managing API keys

Create the key in the portal that covers the events you want:

* **One organization**: go to **Settings > Admin API keys** in the [organization admin portal](/docs/government/org-admin/overview#who-can-access-it) and [create a key](/docs/government/org-admin/admin-api-keys#create-a-key) with **Compliance activity feed** selected. It returns events for that organization only, regardless of who holds the key.
* **Every organization in your tenant**: go to **Settings > Admin API keys** in the [tenant admin portal](/docs/government/tenant-admin/overview), which only tenant administrators can open, select **Compliance activity feed** under **This key can read**, enter a name, click **Create key**, and copy the key before you click **Done**. If the portal shows **Settings > Compliance API keys** instead, a new key there needs only a name. The key returns the events of every organization in the tenant, together with tenant-level activity such as changes to single sign-on, to the list of tenant administrators, and to tenant-wide settings.

Both kinds of key are shown only once, never expire, and are [rotated and revoked](/docs/government/org-admin/admin-api-keys#rotate-or-revoke-a-key) the same way, each on the page where it was created.

## Calling the API

Send a GET request to your Claude for Government host followed by the fixed path `/gateway-api/v1/compliance/activities`, with your key in the `x-api-key` header. The Claude for Government host is the domain name in the address of your organization admin portal. If you are unsure of it, ask your Anthropic representative.

```http theme={null}
GET https://<claude-for-government-host>/gateway-api/v1/compliance/activities?since=<start-time>&limit=500
x-api-key: <your-compliance-api-key>
```

### Query parameters

| Parameter | Description |
| - | - |
| `since` or `created_at.gte` | The earliest event time to return, as an RFC 3339 timestamp or epoch seconds. If you build the URL yourself, write a `+` in an offset as `%2B`. Optional. |
| `until` or `created_at.lte` | The latest event time to return, in the same format. Optional. |
| `after_id` | An opaque cursor that continues from where a previous page left off. Pass the `last_id` value from the previous response. |
| `before_id` | An opaque cursor that pages in the other direction. Pass the `first_id` value from the previous response. Cannot be combined with `after_id`. |
| `actor_ids[]` | Return only events performed by the listed actors. Repeat the parameter to pass more than one. |
| `activity_types[]` | Return only events of the listed types. Repeat the parameter to pass more than one. |
| `limit` | Maximum events per page, from 1 to 5000. Defaults to 100. |
| `order` | `desc` returns events newest first, and `asc` returns them oldest first. Defaults to `desc`. Send the same value with every page: `after_id` continues in that order, and `before_id` goes back the other way. |

If you send `actor_ids` or `activity_types` without `[]`, the API ignores the parameter.

The exclusive bounds `created_at.gt` and `created_at.lt` are also accepted if your collector needs them.

The API serves the most recent 30 days of activity. A lower bound earlier than that is treated as 30 days ago.

A URL over 8 KiB or with more than 256 query parameters returns a `414`. When `actor_ids[]` is the only repeated filter, send at most 135 values in a request.

### Response format

The response is a JSON envelope containing a page of events and the cursors for the next and previous pages.

```json theme={null}
{
  "data": [
    {
      "id": "activity_01js0example000000000000",
      "type": "user.signed_in",
      "created_at": "2026-07-01T14:22:09.412Z",
      "organization_id": "org_00000000-0000-0000-0000-000000000000",
      "organization_uuid": "00000000-0000-0000-0000-000000000000",
      "actor": {
        "type": "user_actor",
        "user_id": "usr_00000000-0000-0000-0000-000000000000",
        "email_address": "person@agency.example.com"
      },
      "user_id": "usr_00000000-0000-0000-0000-000000000000",
      "user_email": "person@agency.example.com"
    }
  ],
  "has_more": true,
  "first_id": "<opaque cursor>",
  "last_id": "<opaque cursor>"
}
```

`created_at` has up to six decimal places of seconds, or none.

A key that returns every organization's events also returns events that belong to no single organization, such as changes to tenant-wide settings, with `organization_id` and `organization_uuid` set to `null`.

The `actor` object identifies who performed the action. Its `type` is one of:

* `user_actor` for a person acting through the product or admin portal.
* `anthropic_actor` for an action performed by Anthropic personnel or systems on your behalf, such as initial provisioning. No individual identity is included.

Each event also carries fields specific to its type, such as the role a user was changed to or the name of a key that was created.

### Identifying users

When one of your own users performs an action, `actor.user_id` and `actor.email_address` name them, including on sign-in events. Actions taken by Anthropic personnel or automated systems appear as `anthropic_actor` with no individual identity, by design.

On every `user.*` activity, two top-level fields identify the user the event is about, so your SIEM can map events back to people in your directory without a separate lookup.

| Field | Description |
| - | - |
| `user_id` | The Claude for Government user ID, in the same `usr_` format as `actor.user_id`. |
| `user_email` | The user's email address at the time of the event. |

The user an event is about is not always the actor. When an administrator changes someone's role, the `actor` block names the administrator and these fields name the user whose role changed.

```json theme={null}
{
  "id": "activity_01js1example000000000000",
  "type": "user.role_changed",
  "created_at": "2026-07-02T09:18:33.205Z",
  "organization_id": "org_00000000-0000-0000-0000-000000000000",
  "organization_uuid": "00000000-0000-0000-0000-000000000000",
  "actor": {
    "type": "user_actor",
    "user_id": "usr_00000000-0000-0000-0000-000000000001",
    "email_address": "tenant-admin@agency.example.com"
  },
  "user_id": "usr_00000000-0000-0000-0000-000000000002",
  "user_email": "person@agency.example.com",
  "old": "owner",
  "new": "primary_owner",
  "by_tenant_admin": true
}
```

On `user.role_changed` or `user.seat_tier_changed`, `by_tenant_admin: true` means that a tenant administrator who isn't a [Primary Owner](/docs/government/org-admin/users#understanding-roles) of the organization made a change that an Owner can't make, such as granting the Primary Owner role. Otherwise, the field is absent.

### Activity types

Event types use a dotted `resource.action` naming convention. The categories emitted today include:

* **Users** such as `user.created`, `user.signed_in`, `user.role_changed`, `user.seat_tier_changed`, `user.deactivated`, and `user.reactivated`.
* **Organizations** such as `org.created`, `org.renamed`, and `org.deactivated`.
* **Credentials** such as `api_key.created` and `api_key.revoked`.
* **Seats and tiers** such as `seat_allocation.set`, `seat_allocation.tier_assigned`, `seat_tier.created`, and `seat_tier.updated`.
* **Configuration** such as `org_config.capabilities_set`.
* **Tenant** such as `tenant.sso_configured`, `tenant.admin_added`, and `tenant.config_set`. Only keys created in the tenant admin portal return these types.

New types may be added over time, so a collector should forward unfamiliar types rather than reject them.

## Connecting to your SIEM

Most deployments run a small scheduled worker that polls the API on a fixed interval, forwards each event to the SIEM's HTTP ingest endpoint, and records a time watermark so the next run picks up where the last one left off. A worker that falls more than 30 days behind cannot recover the gap.

A typical run requests `since=<watermark>`, forwards every event returned, and if `has_more` is true, follows `after_id=<last_id>` for each further page until `has_more` is false. After all pages are drained, advance your watermark to one hour before the newest `created_at` you saw, because an event can reach the feed after a newer one. Event `id` values are stable and unique, so your collector should deduplicate on `id`, and can then safely retry a page or use an overlapping `since` without creating duplicate records in the SIEM.

## When the API is disabled

Your tenant administrator can turn off the **Compliance API** setting on the [tenant Config page](/docs/government/tenant-admin/configuration). When that setting is off, nobody can create a key for this API in the organization or tenant admin portal, and every call to `/gateway-api/v1/compliance/activities` returns a 400 error, including calls made with keys that were valid before the setting changed.

Listing and revoking existing keys in either portal remains available even when the setting is off, so an exposed key can still be revoked.

## Things to know

* The Claude for Government Compliance API is served from the Claude for Government service hostname, not from `api.anthropic.com`. Use the same host you use to reach the admin portal.
* There is no separate Splunk add-on. The polling pattern described under [Connecting to your SIEM](#connecting-to-your-siem) is the reference implementation for a Splunk HTTP Event Collector job.
* The OpenTelemetry export from the Claude applications is a separate log stream, configured with **Telemetry endpoint** on the [Config](/docs/government/config/settings#telemetry-endpoint) page. It carries per-session tool and telemetry events to a collector you specify, while this API carries administrative audit events.
* The Compliance API returns governance and audit events only. It does not return conversation content, files, or anything your users type into Claude.
* Keys created in the tenant admin portal have their own limit of 50 active keys, whatever they read, separate from each organization's [limit](/docs/government/org-admin/admin-api-keys#create-a-key).
* `first_id` and `last_id` are opaque cursors. Pass them back exactly as received rather than constructing them yourself.
* If your network enforces a [tenant restriction](/docs/government/tenant-admin/tenant-restrictions), the same restriction applies to Compliance API requests.