# Config at the organization level
Source: https://claude.com/docs/government/org-admin/configuration

Set product settings for everyone in your organization on the Config page, and see how connectors and plugins inherited from your tenant behave there.

> **Who this is for:** Organization owners who set product behavior for everyone in their organization.

In the organization view of the admin portal, go to **Settings > Config**. The Config page works the same way at the tenant and organization levels, with the same list of settings. See [How Config works](/docs/government/config/overview) for how levels, locks, and groups combine, and [Available settings](/docs/government/config/settings) for what each setting does.

A setting marked **Locked by your tenant** can be changed only by a tenant administrator; see [Locks](/docs/government/config/overview#locks). Connectors and plugins the tenant has added are labeled **Inherited from your tenant** and cannot be changed from here. A connector or plugin you add with the same name takes priority over the inherited one for your members. See [Change or stop an inherited connector](/docs/government/connectors/overview#change-or-stop-an-inherited-connector) and [Where plugins are added](/docs/government/config/plugins-and-connectors#where-plugins-are-added).