# Organization administration
Source: https://claude.com/docs/government/org-admin/overview

Manage the people, seats, and settings for a single organization within your agency: users, roles, seat tiers, usage, billing, and Config.

> **Who this portal is for:** Organization owners. If you manage multiple organizations across your agency, see the [Tenant administration](/docs/government/tenant-admin/overview) guide instead.

The organization admin portal is where you manage the people, seats, and settings for a single organization in Claude for Government.

<video aria-label="Video walkthrough: Organization owners: users, seat tiers, and Readiness" />

Video: Organization owners: users, seat tiers, and Readiness (1 min 48 s). Narrated with an AI-generated voice, with on-screen captions.

[Transcript](/docs/government/video-walkthroughs#users-seat-tiers-and-readiness-for-organization-owners)

## Key concepts

In an organization, a member's [role](/docs/government/org-admin/users#understanding-roles) decides what they can manage, and their [seat tier](/docs/government/org-admin/seat-tiers) decides which models they can use and how much. For how organizations fit into your agency's tenant, see [How your deployment is organized](/docs/government/overview#how-your-deployment-is-organized).

## Who can access it

You can reach the organization admin portal if your role in the organization is **Owner** or **Primary Owner**. Users who hold the standard **User** role are redirected to their personal account page instead.

> **For tenant administrators:** You can also open this portal for any organization in your tenant. When the tenant has more than one organization, an organization switcher appears at the top of the admin view so you can choose which one you're managing. All the changes you make while acting as an organization apply to that organization, and the audit trail records your own identity as the actor.

## Getting around

You can reach the [user view](/docs/government/account/overview) from the **Switch to user view** link in the page footer. If you are also a tenant administrator, the footer additionally offers **Switch to tenant view**.

## Pages in this portal

* **[Setup wizard](/docs/government/org-admin/setup-wizard)**: finish setting up a new organization
* **[Users](/docs/government/org-admin/users)**: find users, change their role or seat tier, and check their usage
* **[Seats](/docs/government/org-admin/seats)**: see how many seats of each tier your organization has and how many are currently in use
* **[Tiers](/docs/government/org-admin/seat-tiers)**: review the Anthropic-managed seat tiers and create your own tiers with custom model access and spend limits
* **[Group mappings](/docs/government/org-admin/provisioning)**: map directory groups to seat tiers and roles so that users added through your directory land in the right place automatically
* **[Analytics](/docs/government/org-admin/analytics)**: review requests, tokens, and top users over time across your organization
* **[Billing](/docs/government/org-admin/billing)**: see the billing account that funds your organization and any spend caps
* **[Readiness](/docs/government/org-admin/readiness)**: see what is blocking users from using Claude and where each item is resolved
* **[Config](/docs/government/org-admin/configuration)**: adjust product settings, such as which products members get, for everyone in your organization
* **[Admin API keys](/docs/government/org-admin/admin-api-keys)**: create and manage the read-only keys your tools use with the [Compliance API](/docs/government/org-admin/compliance-api) and the [Analytics API](/docs/government/org-admin/analytics-api)

The **Billing** and **Group mappings** tabs appear in the navigation only when they apply to your organization, and each of those pages says when.

> [!NOTE]
>
> Single sign-on and the SCIM provisioning connection are configured at the tenant level, so they are managed on the [tenant portal's Identity and access page](/docs/government/tenant-admin/identity-and-access) rather than here. The routing rules that place people in your organization are managed there too, by tenant administrators.

## How changes take effect

Most changes you make in this portal take effect immediately. Changing a user's seat tier, updating a spend limit, or resetting a user's rate limits applies to their very next request. For when settings on the **Config** page reach your users' Claude applications, see [When changes take effect](/docs/government/config/overview#when-changes-take-effect).