# Group mappings
Source: https://claude.com/docs/government/org-admin/provisioning

Map directory groups to seat tiers and roles in your organization, and see how mappings are applied and what a deactivation in your directory does.

> **Who this is for:** Organization owners who want directory groups to drive seat tiers and roles automatically.

Once a SCIM connection is in place, your directory groups appear here and you can map each one to a **seat tier** (a named level of access that determines which Claude models and usage limits a user gets) and a **role** (which controls whether a user can access this admin portal).

You choose from all the groups synced to your tenant, and the mappings you add apply only to your organization's members.

> [!NOTE]
>
> The **Group mappings** tab only appears in the navigation if automatic directory provisioning has been set up for your tenant. If you don't see the tab, your tenant administrator has not connected a directory. These cases are covered on other pages:
>
> * **SCIM connection**: the base URL and secret token are set up once for the whole tenant under [SCIM provisioning](/docs/government/tenant-admin/identity-and-access#scim-provisioning) on the tenant portal's Identity and access page
> * **Group to organization routing**: mapping directory groups to organizations is handled under [Provisioning rules](/docs/government/tenant-admin/identity-and-access#provisioning-rules-scim) on the same page

## Group to seat tier

To add a mapping, choose a group and a tier and click **Add**. Members of the group are moved to that tier, existing users included. To change a group's tier, click **Remove** on its mapping and add a new one. Each group can be mapped to at most one tier.

* **Someone who leaves a mapped group, or whose group's mapping is removed,** keeps the tier, with its models and spend limits, until another mapping or an owner moves them. On a tier with a seat limit, a [reconciliation](#how-mappings-are-applied) can move them too.
* **Mapping a group to a tier with a seat limit** can move other people off it. At a reconciliation, provisioned users on it who are in no mapped group can be moved to the tier in [step 3](/docs/government/org-admin/seats#how-seats-are-assigned-automatically) if it comes before theirs. On the tier marked **New members start here**, they stay.

If no groups have appeared at all, ask your tenant administrator to assign groups to the Claude for Government application in your identity provider and run a provisioning sync first.

## Group to role

Make your first role mapping a group that holds all your Owners, mapped to **Owner**. An Owner left out of it can lose access to this portal. You cannot map a group to Primary Owner; grant that role on the [Users](/docs/government/org-admin/users) page.

While this organization has no group-to-role mapping, members keep their roles unless a rule [moves them to another organization](/docs/government/tenant-admin/identity-and-access#when-rules-move-people). Once it has one, every member [linked to your directory](/docs/government/tenant-admin/identity-and-access#existing-accounts-when-you-connect-scim) except a Primary Owner gets their mapped role, or **User** if none of their groups is mapped. So you don't need to map any group to **User**.

## How mappings are applied

Each push from your identity provider is applied to your user list by a reconciliation pass.

* **After a mapping change.** Adding or removing a mapping starts a full reconciliation, so existing users are re-evaluated without waiting for your identity provider's next sync. In a very large directory, it can take hours.
* **Several mapped groups.** When a provisioned user belongs to several groups mapped to a seat tier, the one highest in your tenant's [group priority](/docs/government/tenant-admin/identity-and-access#directory-groups) decides. For roles, an order you can't see or change decides, and **User** can win over **Owner**. So don't map a group that includes your Owners, such as an all-staff group, to **User**.
* **No mapped group.** See [How seats are assigned automatically](/docs/government/org-admin/seats#how-seats-are-assigned-automatically).
* **No free seats.** If a new person's mapped or marked tier is full, provisioning doesn't add them yet. An existing member whose mapped tier is full keeps their current tier or stays **Unassigned**. They are tried again at each full reconciliation, which changing seat allocations or mappings starts, and when your directory updates their entry.

## What your directory controls

* Provisioning is the source of truth while it is connected. A seat tier (**Unassigned** included) or role you set manually on the [Users](/docs/government/org-admin/users) page can be overwritten on the next reconciliation. Make permanent changes in your directory or in your group mappings instead.
* Deactivating a user in your directory deactivates their linked account in Claude for Government and releases its seat, unless provisioning refuses the deactivation. Reactivating them in the directory reactivates them here if a seat is free for them. If they stay deactivated, free a seat for them, then deactivate and reactivate them in your directory.
* Provisioning will not deactivate or demote a Primary Owner, or deactivate your tenant's only active tenant administrator. To deactivate a Primary Owner, first change their role on the [Users](/docs/government/org-admin/users) page (if they are the only one, make someone else Primary Owner first), then have your directory send or resend the deactivation.
* Provisioning can also refuse to deactivate a user whose account is not yet linked to your directory: see [Existing accounts when you connect SCIM](/docs/government/tenant-admin/identity-and-access#existing-accounts-when-you-connect-scim).