# Readiness
Source: https://claude.com/docs/government/org-admin/readiness

Readiness checks for your organization: what the checks on credits, spend caps, seats, seat tiers, models, and products mean, and who can clear each one.

> **Who this is for:** Organization owners who are setting up an organization for the first time, or who need to find out why their users are unable to use Claude.

The **Readiness** page shows what this organization still needs before its members can use Claude, and where each item is resolved. To open it, go to **Settings > Readiness** in the organization admin portal. You would normally work through it once when the organization is first set up and then return whenever the **Settings** menu shows a notification dot. The dot means a required step is unfinished.

The first unfinished required step explains why it is blocked, and either offers a button that takes you to the page where the fix is made or names who it is waiting on, such as **Waiting on Anthropic** or **Waiting on your tenant admin**. Other unfinished steps are under **Also review**, each with its reason. Check them too if members can't use Claude.

Your tenant administrator can clear the steps that wait on them from the [tenant Readiness page](/docs/government/tenant-admin/readiness), which shows every organization's checklist in one place.

## What the checks mean

The table shows what a check means when it is unfinished, and who can clear it.

| Check | What it means | Who clears it |
| - | - | - |
| **Activate the organization** | This organization has been deactivated. While it is inactive its members cannot sign in and none of the other checks can be cleared. | Anthropic |
| **Assign a seat tier to the organization** | No seat tier is available to this organization. Until one is, no member can be given a seat. | You, or whoever the step names |
| **Add credits** | The billing account your organization draws from needs credits. Until it has them, every message from a user on a [self-managed tier](/docs/government/org-admin/seat-tiers#anthropic-managed-versus-self-managed-tiers) is refused. | Only Anthropic can add credits |
| **Raise the organization's spend cap** | A tenant administrator has set a spend cap on your organization that is too low to cover a request. Every request from a user on a self-managed tier is refused until the cap is raised or cleared. | Only a tenant administrator can change caps |
| **Assign a model to your seat tier** | No seat tier in this organization both allows a usable model and has usage limits high enough for one request, so nobody can send a message regardless of credits or seats. | You, on the [Seat tiers](/docs/government/org-admin/seat-tiers) page, by adding a model or raising the tier's limits. Anthropic, for a tier you can't edit |
| **Allocate seats** | New members arrive without a seat and cannot send messages. | Your tenant administrator, or the organization that manages your billing account: see [Seats](/docs/government/org-admin/seats) |
| **Assign seat tiers to members** | An active member has no seat tier, and a member without one cannot use Claude. | You, on the [Users](/docs/government/org-admin/users) page, when a seat is free. A member without a seat shows **Unassigned** there. See also [How seats are assigned automatically](/docs/government/org-admin/seats#how-seats-are-assigned-automatically) |
| **Enable a product** | No Claude product, such as Claude Desktop, Claude Code, or Claude for Microsoft 365, is enabled for this organization. With nothing enabled, no client application can start. | You or your tenant administrator, on the [Config](/docs/government/org-admin/configuration) page |