# Seat tiers
Source: https://claude.com/docs/government/org-admin/seat-tiers

Seat tiers set which Claude models a user can access and how much they can spend. Organization owners create and manage their own seat tiers.

> **Who this is for:** Organization owners who need to review the seat tiers available to their organization or define their own.

A **seat tier** bundles together which Claude models a user may access and how much they may spend in a given period. Every user sits on exactly one tier (or is unassigned). The **Tiers** page lists the tiers available to your organization. A switch below the list also shows the tiers that your organization has no seats on. To open the page, go to **People > Tiers** in the [organization admin portal](/docs/government/org-admin/overview#who-can-access-it). Tenant administrators reach that portal through **Switch to org view** in the tenant view's footer.

> [!NOTE]
>
> These tasks are covered on other pages:
>
> * **Put a user on a tier**: see [Assigning a seat tier](/docs/government/org-admin/users#assigning-a-seat-tier)
> * **Turn a Claude product on or off**: see [Product availability](/docs/government/config/settings#product-availability)

The tiers your organization creates are **self-managed tiers**, and only your organization can use them. They draw from the credits in the [billing account](/docs/government/org-admin/billing) your organization spends from, so requests from people on them are refused while the account has no credits or your organization has reached a spend cap. They have no seat limit unless one is set.

> [!NOTE]
>
> **Anthropic-managed tiers.** If your agency buys seats, Anthropic sets up your tiers, and you don't need to create any. You can't delete an Anthropic-managed tier or change what it allows, and its spend limits aren't shown. To start new members on one, go to **People > Tiers**, open the tier, select [**New members start here**](/docs/government/org-admin/seats#how-seats-are-assigned-automatically), and click **Save**. These tiers don't draw from credits, so people on them keep working while the account has none.

## Creating a self-managed tier

You can create, edit, and delete self-managed tiers only if your tenant has [allowed organizations to manage their own seat tiers](/docs/government/config/settings#let-organizations-manage-their-own-seat-tiers). Go to **People > Tiers**, click **New seat tier**, and fill in the form. If you don't see the button, a tenant administrator can turn on that setting. If it is already on, contact your Anthropic representative.

> [!WARNING]
>
> Make sure your [billing account](/docs/government/org-admin/billing) has credits before anyone is placed on the tier, or their requests are refused.

* **Five-hour spend limit** sets how much each user on this tier can spend in a 5-hour window, expressed in dollars. When a user reaches this amount, further requests are refused until the limit [resets](/docs/government/account/usage#reading-the-reset-times).
* **Seven-day spend limit** does the same for a 7-day window. Both limits apply at the same time, so whichever is reached first stops the user.
* **Allowed models** controls which [Claude models](/docs/government/desktop/models) users on this tier may use. If you leave it empty, users on the tier have no model access. Claude Desktop's model picker leaves out models marked **Deprecated**, so allow at least one model that isn't.
* **Default model** sets the model that new chats, tasks, and Code sessions in Claude Desktop start on, chosen from the tier's allowed models. It applies to users who haven't picked a model or effort level in the model picker.
* Select **Always start with the default model** to start every new chat, task, and Code session on the default model. Requires a **Default model** and Claude Desktop 2.110.0 or later.
* **New members start here** makes this the tier that people start on when they join your organization, as described under [How seats are assigned automatically](/docs/government/org-admin/seats#how-seats-are-assigned-automatically). Turning it on here turns it off for any other tier. On a tier with a seat limit and a mapped group, turning it off can move provisioned users who are in no mapped group [to another tier](/docs/government/org-admin/provisioning#group-to-seat-tier).
* **Sort order** sets this tier's place in the order that tiers with a seat limit take new members, lowest number first. See [How seats are assigned automatically](/docs/government/org-admin/seats#how-seats-are-assigned-automatically).

## Viewing and editing a tier

Go to **People > Tiers**, open a self-managed tier, and use its **Edit** form.

* Changes to spend limits and allowed models take effect immediately for every user on the tier: if you lower the spend limit, a user who is already over the new limit will be blocked on their next request until the limit resets.
* Changes to **Default model** and **Always start with the default model** reach users when Claude Desktop next [refreshes its configuration](/docs/government/config/overview#when-changes-take-effect), and a new default appears the next time they start Claude Desktop. When you set or change a tier's **Default model**, Claude Desktop prompts users on that tier who have the app open [to restart](/docs/government/config/settings#restart-deadline-for-configuration-changes). To avoid the prompt, set a tier's **Default model** before its users first open Claude Desktop.

If a banner that begins **Anthropic has provided default seat tiers** appears in the organization admin portal, Anthropic has set up a self-managed seat tier for your organization to review. Click **Review seat tiers**, then adjust the tier in the **Edit** form and click **Save**, or click **Keep these values**.

## Deleting a tier

Go to **People > Tiers**, open a self-managed tier, and click **Delete** to remove it entirely. Deletion is permanent.

If any users are still assigned to it, or any group mapping on the [Group mappings](/docs/government/org-admin/provisioning) page points at it, the delete is refused. Reassign or remove those references first, then delete the tier.