# Seats
Source: https://claude.com/docs/government/org-admin/seats

See how many seats of each tier your organization holds and how many are assigned, and how new and unassigned users get a seat tier.

> **Who this is for:** Organization owners who need to see how many seats of each tier are available and how many are in use.

The **Seats** page shows how many seats your organization has for each [seat tier](/docs/government/org-admin/seat-tiers#the-tier-list) and how many of them are currently assigned to users. For each tier, **Assigned** is how many of your users are on that tier, and **Limit** is the number of seats your organization has been allocated. You cannot assign more users to a tier than its limit allows, and a self-managed tier [may have no limit](/docs/government/org-admin/seat-tiers#anthropic-managed-versus-self-managed-tiers). The **Assigned** count includes only [active users](/docs/government/org-admin/users#deactivated-users).

> [!NOTE]
>
> The **Seats** page is read-only. These tasks are covered on other pages:
>
> * **Move a user onto a different tier**: use the [Users](/docs/government/org-admin/users#assigning-a-seat-tier) page
> * **Create or edit self-managed tiers**: use the [Tiers](/docs/government/org-admin/seat-tiers) page
> * **Change how many seats your organization holds**: ask a [tenant administrator](/docs/government/tenant-admin/seats#change-seat-allocations), unless your organization manages its own billing account. Then a [Primary Owner](/docs/government/org-admin/users#understanding-roles) uses [Seats](/docs/government/org-admin/billing#seats) on the Billing page.

## How seats are assigned automatically

Someone who joins your organization gets the first of these that applies:

1. The tier one of their directory groups is [mapped to](/docs/government/org-admin/provisioning#group-to-seat-tier).
2. The tier marked **New members start here** on the [Tiers](/docs/government/org-admin/seat-tiers) page.
3. The tier with a **Limit**, a free seat, and the lowest **Sort order**.

If their mapped or marked tier is full, they get no seat, even if another tier has one free. If a full tier is the reason, someone new from your directory [isn't added yet](/docs/government/org-admin/provisioning#how-mappings-are-applied).

Anyone else with no seat is **Unassigned** and has no model access. Adding more seats later seats only those of them in a mapped group. For the rest, an owner can [choose a tier](/docs/government/org-admin/users#assigning-a-seat-tier), and so can a tenant administrator from your organization's admin view.

> [!NOTE]
>
> **Tiers with a seat limit.** A self-managed tier has no **Limit** unless one is set for it. People who hold a seat stay put when a **Limit** or **Sort order** changes, though [mapping groups to tiers](/docs/government/org-admin/provisioning#group-to-seat-tier) can move some.