# Setup wizard
Source: https://claude.com/docs/government/org-admin/setup-wizard

Setup wizard for a new organization: how to open it, and what the seat tiers, seats and credits, products, and finish steps cover.

> **Who this is for:** Organization owners setting up a newly created organization, or returning to finish setup later.

When a tenant administrator creates your organization and names you as its primary owner, a few things still need to be in place before your team can use Claude. The setup wizard walks you through those items in order, shows you which ones are already done, and tells you when something is waiting on someone else.

Until setup is complete, a banner reading **A few steps remain before your team can use Claude** appears in the organization admin portal. Click **Resume setup** in that banner to open the wizard. The banner goes away once every required item is complete, and it reappears on its own if a required item later becomes incomplete, for example if a spend cap is set too low.

Use **Continue later** on any step to leave the wizard, and come back through the banner whenever you are ready. The wizard makes the same changes as the matching pages in the admin portal.

## Wizard steps

* **Welcome.** Single sign-on and provisioning are configured by your tenant administrator rather than here, so your members will appear in this organization once they sign in through the tenant's identity provider, if your tenant administrator's routing rules send them here.
* **Seat tiers.** This step lists every tier available to your organization. See [Seat tiers](/docs/government/org-admin/seat-tiers#creating-a-self-managed-tier) for more on creating and editing tiers.
* **Seats & credits.** [Seats](/docs/government/org-admin/seats) are allocated outside the wizard, and Anthropic adds credits to the [billing account](/docs/government/org-admin/billing) your organization draws from, so this step is a status display rather than a form. Each line is a check from the [Readiness](/docs/government/org-admin/readiness#what-the-checks-mean) page and names who it is waiting on.
* **Products.** These are the Claude products your members sign in to, such as Claude Desktop, Claude Code, and Claude for Microsoft 365. Turning a product on allows your members to sign in to that application, unless your tenant administrator has turned it off for the whole tenant. This step is marked **Optional** in the step list. A product that is not available appears with its switch disabled and a note to contact Anthropic. You can change these switches later from the [Config](/docs/government/org-admin/configuration) page.
* **Finish.** The final step shows the full readiness checklist for your organization. For what the checks mean, see [Readiness](/docs/government/org-admin/readiness#what-the-checks-mean).