# Users
Source: https://claude.com/docs/government/org-admin/users

Find a user, change their role or seat tier, sign them out everywhere, deactivate or reactivate them, reset their usage limits, and see what each role can do.

> **Who this is for:** Organization owners who need to manage individual users' roles, seat tiers, and usage limits.

The **Users** page lists everyone in your organization and lets you manage their access. Use **Filters** to narrow the list by role or seat tier, or to include deactivated accounts.

> [!NOTE]
>
> These cases are covered on other pages:
>
> * **Adding people to your organization**: see [How people get access](/docs/government/overview#how-people-get-access)
> * **Users your directory provisions**: provisioning can overwrite a role or seat tier you set here, **Unassigned** included, as described under [What your directory controls](/docs/government/org-admin/provisioning#what-your-directory-controls)

## Understanding roles

A **role** controls what a person can do in the admin portal. It has no effect on which Claude models they can use or how much they can use them; those are controlled by the [seat tier](/docs/government/org-admin/seat-tiers).

* A **User** can use the Claude products but has no admin access.
* An **Owner** can access this organization admin portal and manage its users, seats, and settings.
* A **Primary Owner** can do everything an Owner can, and can also grant or remove the Primary Owner role and change a Primary Owner's seat tier.

There are no additional roles such as Billing or Developer. Tenant administrator access is a separate tenant-level membership managed on the [Admins](/docs/government/tenant-admin/admins) page, not an organization role. A tenant administrator can grant or remove the Primary Owner role and change a Primary Owner's seat tier, unless your organization [manages its own billing account](/docs/government/org-admin/billing#seats).

An organization may have up to three active Primary Owners. If your organization no longer has a Primary Owner who can sign in, ask a tenant administrator to promote a replacement, unless your organization [manages its own billing account](/docs/government/org-admin/billing#seats). If it does, contact Anthropic instead to have a new Primary Owner appointed. Until then, your Owners and tenant administrators can keep managing users and settings.

## Change a role

Use the **Role** dropdown on a user's card to change their role. The change applies immediately, and a user who is promoted to Owner can open the admin portal as soon as they refresh.

The following safeguards apply and the dropdown will refuse the change if any of them would be violated.

* You cannot change your own role.
* An Owner can freely move people between User and Owner, but can't grant or remove the [Primary Owner](#understanding-roles) role.
* You cannot demote the organization's only active Primary Owner. Promote a second person to Primary Owner first, then demote the original.
* You cannot promote a deactivated user to Primary Owner. Reactivate them first.

## Assigning a seat tier

Use the **Seat tier** dropdown to move a user onto a different tier or back to **Unassigned**. An unassigned user has no model access, but keeps their account and any admin access.

* A tier marked **(at capacity)** has no seats remaining and can't be selected.
* A tier listed under **No seats in this organization** can't be selected until your organization is [given seats on it](/docs/government/tenant-admin/seats#change-seat-allocations).
* An Owner can't change a [Primary Owner's](#understanding-roles) seat tier.
* If one of the user's directory groups is mapped to another seat tier, the mapping puts them back on it, so first change the [mapping](/docs/government/org-admin/provisioning#group-to-seat-tier) or the user's groups.

Changing a user's tier takes effect on their very next request. If you move someone to a tier with a different set of allowed models, any model that is not among their new tier's allowed models becomes unavailable to them immediately. Moving a user between tiers does not reset their usage counters, which are measured against the new tier's limit on their next request.

## Reset usage limits

Every [seat tier](/docs/government/org-admin/seat-tiers) sets a **5-hour** and a **7-day** spend limit for each user. When a user reaches either limit, further requests are refused until that limit resets. The **Usage** bars on a user's card show how much of the user's 5-hour and 7-day spend limits are currently used. Hover over the bars to see when each limit resets.

If a user has hit a limit and you want them to continue working immediately, use **Reset usage limits** in the **…** menu on their card. The action appears only while the [**Let organizations manage their own seat tiers**](/docs/government/config/settings#let-organizations-manage-their-own-seat-tiers) setting is on, which a tenant administrator can change. You cannot reset limits for users on [Anthropic-managed tiers](/docs/government/org-admin/seat-tiers#anthropic-managed-versus-self-managed-tiers). A reset clears what the user has used of both limits. Their usage still shows on the [Analytics](/docs/government/org-admin/analytics) page.

## Sign out everywhere

The **…** menu on each card has **Sign out everywhere**, which ends every session the user has open, in the browser and in Claude apps on all their devices. They can sign in again unless their account is deactivated.

## Deactivated users

To end a user's access, first end their sign-in at your identity provider. Then select **Deactivate** in the **…** menu on their card. This signs the account out everywhere, refuses sign-in to it, and releases its [seat](/docs/government/org-admin/seats). Any [admin API key](/docs/government/org-admin/admin-api-keys#rotate-or-revoke-a-key) they could have seen keeps working until you revoke it. If your directory lists the person, deactivate or remove them there too, because an active entry with the same email address can give them access again.

**Deactivate** is off for a Primary Owner until their [role is changed](#change-a-role), and for a tenant administrator until their [admin access is removed](/docs/government/tenant-admin/admins#removing-a-tenant-administrator).

To reactivate an account, turn on **Show deactivated** under **Filters** and select **Reactivate** in the **…** menu on their card. The account keeps its role but not its [seat tier](#assigning-a-seat-tier).

If the menu says **Managed by your identity provider**, deactivate or reactivate the user [in the directory](/docs/government/org-admin/provisioning#what-your-directory-controls) instead.

Deactivating a user leaves their Claude Desktop conversations and projects on the devices they used. To remove them, see [Removing data](/docs/third-party/claude-desktop/data-storage#removing-data) in the Claude Desktop documentation.

## Copy user email addresses

To email everyone in your organization, select the **Copy user email addresses** button at the top of the **Users** page. The page that opens lists every user's email address except deactivated users.